# <Entry name>

<!-- Copy this file into your entry's folder as README.md, fill in every section, delete the comments. Work through PREFLIGHT.md before opening a pull request. -->

One or two sentences: what this is and why we are sharing it.

## What this shows

What a reader should take away. Be specific about the capability, pattern or setup being demonstrated.

## Demo

A screenshot, GIF or short video, or a link to one. Keep binary assets small; link out for anything large.

## How it was built

- **Model:** the publicly available model(s) used, by public name. Anything built before a launch must be re-run on the public model before it lands here.
- **Prompt(s):** the exact prompt(s), inline or in a `prompts/` folder.
- **Transcript:** link to the session transcript if it can be shared, otherwise say why not.
- **Iterations:** what you tried, what did not work, and what you changed. This is the most useful part; do not skip it.

## Run it

**Requirements:** accounts, environment variables (with a `.env.example` if there are any) and anything else needed that is not in the Dependencies table below.

**Steps:**

1. ...
2. ...

## Notes / limitations

Known rough edges, things that are hard-coded, what you would do differently, and anything a reader should not rely on.

## Dependencies

<!-- One row per runtime or build dependency. Use the SPDX identifier for the license (MIT, Apache-2.0, BSD-3-Clause, ISC, ...). Flag anything that is not permissive in the pull request. Write "None" if the entry has no dependencies. -->

| Name | Version | License (SPDX) | Source |
| --- | --- | --- | --- |
| ... | ... | ... | ... |

## Third-party notices

<!-- One line per third-party product, service or mark named in this entry. Delete the section body and write "None" if there are none. -->

[Product] is a trademark of [Owner]; use here is descriptive and implies no endorsement.

---

Shared as-is as part of claude-code-playground. Not an official Anthropic product; no support or maintenance is implied. See the root README and LICENSE.
